---
name: build-mcp-app
description: This skill should be used when the user wants to build an "MCP app", add "interactive UI" or "widgets" to an MCP server, "render components in chat", build "MCP UI resources", make a tool that shows a "form", "picker", "dashboard" or "confirmation dialog" inline in the conversation, or mentions "apps SDK" in the context of MCP. Use AFTER the build-mcp-server skill has settled the deployment model, or when the user already knows they want UI widgets.
version: 0.1.0
---

# Build an MCP App (Interactive UI Widgets)

An MCP app is a standard MCP server that **also serves UI resources** — interactive components rendered inline in the chat surface. Build once, runs in Claude *and* ChatGPT and any other host that implements the apps surface.

The UI layer is **additive**. Under the hood it's still tools, resources, and the same wire protocol. If you haven't built a plain MCP server before, the `build-mcp-server` skill covers the base layer. This skill adds widgets on top.

> **Testing in Claude:** Add the server as a custom connector in claude.ai (via a Cloudflare tunnel for local dev) — this exercises the real iframe sandbox and `hostContext`. See https://claude.com/docs/connectors/building/testing.

## Claude host specifics

| `_meta.ui.*` key | Where | Effect |
|---|---|---|
| `resourceUri` | tool | Which `ui://` resource the host renders for this tool's results. |
| `visibility: ["app"]` | tool | Hide a widget-only helper tool (e.g. geometry/image fetcher called via `callServerTool`) from Claude's tool list. |
| `prefersBorder: false` | resource | Drop the host's outer card border (mobile). |
| `csp.{connectDomains, resourceDomains, baseUriDomains}` | resource | Declare external origins; default is block-all. `frameDomains` is currently restricted in Claude. |

- `hostContext.safeAreaInsets: {top, right, bottom, left}` (px) — honor these for notches and the composer overlay.
- Directory submission requires OAuth or **authless** (`none`) — static bearer is private-deploy only and blocks listing — plus tool `annotations` and 3–5 PNG screenshots; see `references/directory-checklist.md`.

---

## When a widget beats plain text

Don't add UI for its own sake — most tools are fine returning text or JSON. Add a widget when one of these is true:

| Signal | Widget type |
|---|---|
| Tool needs structured input Claude can't reliably infer | Form |
| User must pick from a list Claude can't rank (files, contacts, records) | Picker / table |
| Destructive or billable action needs explicit confirmation | Confirm dialog |
| Output is spatial or visual (charts, maps, diffs, previews) | Display widget |
| Long-running job the user wants to watch | Progress / live status |

If none apply, skip the widget. Text is faster to build and faster for the user.

---

## Widgets vs Elicitation — route correctly

Before building a widget, check if **elicitation** covers it. Elicitation is spec-native, zero UI code, works in any compliant host.

| Need | Elicitation | Widget |
|---|---|---|
| Confirm yes/no | ✅ | overkill |
| Pick from short enum | ✅ | overkill |
| Fill a flat form (name, email, date) | ✅ | overkill |
| Pick from a large/searchable list | ❌ (no scroll/search) | ✅ |
| Visual preview before choosing | ❌ | ✅ |
| Chart / map / diff view | ❌ | ✅ |
| Live-updating progress | ❌ | ✅ |

If elicitation covers it, use it. See `../build-mcp-server/references/elicitation.md`.

---

## Architecture: two deployment shapes

### Remote MCP app (most common)

Hosted streamable-HTTP server. Widget templates are served as **resources**; tool results reference them. The host fetches the resource, renders it in an iframe sandbox, and brokers messages between the widget and Claude.

```
┌──────────┐  tools/call   ┌────────────┐
│  Claude  │─────────────> │ MCP server │
│   host   │<── result ────│  (remote)  │
│          │  + widget ref │            │
│          │               │            │
│          │ resources/read│            │
│          │─────────────> │  widget    │
│ ┌──────┐ │<── template ──│  HTML/JS   │
│ │iframe│ │               └────────────┘
│ │widget│ │
│ └──────┘ │
└──────────┘
```

### MCPB-packaged MCP app (local + UI)

Same widget mechanism, but the server runs locally inside an MCPB bundle. Use this when the widget needs to drive a **local** application — e.g., a file picker that browses the actual local disk, a dialog that controls a desktop app.

For MCPB packaging mechanics, defer to the **`build-mcpb`** skill. Everything below applies to both shapes.

---

## How widgets attach to tools

A widget-enabled tool has **two separate registrations**:

1. **The tool** declares a UI resource via `_meta.ui.resourceUri`. Its handler returns plain text/JSON — NOT the HTML.
2. **The resource** is registered separately and serves the HTML.

When Claude calls the tool, the host sees `_meta.ui.resourceUri`, fetches that resource, renders it in an iframe, and pipes the tool's return value into the iframe via the `ontoolresult` event.

```typescript
import { McpServer } from "@modelcontextprotocol/sdk/server/mcp.js";
import { registerAppTool, registerAppResource, RESOURCE_MIME_TYPE }
  from "@modelcontextprotocol/ext-apps/server";
import { z } from "zod";

const server = new McpServer({ name: "contacts", version: "1.0.0" });

// 1. The tool — returns DATA, declares which UI to show
registerAppTool(server, "pick_contact", {
  description: "Open an interactive contact picker",
  annotations: { title: "Pick Contact", readOnlyHint: true },
  inputSchema: { filter: z.string().optional() },
  _meta: { ui: { resourceUri: "ui://widgets/contact-picker.html" } },
}, async ({ filter }) => {
  const contacts = await db.contacts.search(filter);
  // Plain JSON — the widget receives this via ontoolresult
  return { content: [{ type: "text", text: JSON.stringify(contacts) }] };
});

// 2. The resource — serves the HTML
registerAppResource(
  server,
  "Contact Picker",
  "ui://widgets/contact-picker.html",
  {},
  async () => ({
    contents: [{
      uri: "ui://widgets/contact-picker.html",
      mimeType: RESOURCE_MIME_TYPE,
      text: pickerHtml,  // your HTML string
    }],
  }),
);
```

The URI scheme `ui://` is convention. The mime type MUST be `RESOURCE_MIME_TYPE` (`"text/html;profile=mcp-app"`) — this is how the host knows to render it as an interactive iframe, not just display the source.

---

## Widget runtime — the `App` class

Inside the iframe, your script talks to the host via the `App` class from `@modelcontextprotocol/ext-apps`. This is a **persistent bidirectional connection** — the widget stays alive as long as the conversation is active, receiving new tool results and sending user actions.

```html
<script type="module">
  /* ext-apps bundle inlined at build time → globalThis.ExtApps */
  /*__EXT_APPS_BUNDLE__*/
  const { App } = globalThis.ExtApps;

  const app = new App({ name: "ContactPicker", version: "1.0.0" }, {});

  // Set handlers BEFORE connecting
  app.ontoolresult = ({ content }) => {
    const contacts = JSON.parse(content[0].text);
    render(contacts);
  };

  await app.connect();

  // Later, when the user clicks something:
  function onPick(contact) {
    app.sendMessage({
      role: "user",
      content: [{ type: "text", text: `Selected contact: ${contact.id}` }],
    });
  }
</script>
```

The `/*__EXT_APPS_BUNDLE__*/` placeholder gets replaced by the server at startup with the contents of `@modelcontextprotocol/ext-apps/app-with-deps` — see `references/iframe-sandbox.md` for why this is necessary and the rewrite snippet. **Do not** `import { App } from "https://esm.sh/..."`; the iframe's CSP blocks the transitive dependency fetches and the widget renders blank.

| Method | Direction | Use for |
|---|---|---|
| `app.ontoolresult = fn` | Host → widget | Receive the tool's return value |
| `app.ontoolinput = fn` | Host → widget | Receive the tool's input args (what Claude passed) |
| `app.sendMessage({...})` | Widget → host | Inject a message into the conversation |
| `app.updateModelContext({...})` | Widget → host | Update context silently (no visible message) |
| `app.callServerTool({name, arguments})` | Widget → server | Call another tool on your server |
| `app.openLink({url})` | Widget → host | Open a URL in a new tab (sandbox blocks `window.open`) |
| `app.getHostContext()` / `app.onhostcontextchanged` | Host → widget | Theme, host CSS vars, `containerDimensions`, `displayMode`, `deviceCapabilities` |
| `app.requestDisplayMode({mode})` | Widget → host | Ask for `inline` / `pip` / `fullscreen` |
| `app.downloadFile({name, mimeType, content})` | Widget → host | Host-mediated download (base64 content) |
| `new App(info, caps, {autoResize: true})` | — | Iframe height tracks rendered content |

`sendMessage` is the typical "user picked something, tell Claude" path. `updateModelContext` is for state that Claude should know about but shouldn't clutter the chat. `openLink` is **required** for any outbound navigation — `window.open` and `<a target="_blank">` are blocked by the sandbox attribute.

**What widgets cannot do:**
- Access the host page's DOM, cookies, or storage
- Make network calls to arbitrary origins (CSP-restricted — route through `callServerTool`)
- Open popups or navigate directly — use `app.openLink({url})`
- Load remote images reliably — inline as `data:` URLs server-side

Keep widgets **small and single-purpose**. A picker picks. A chart displays. Don't build a whole sub-app inside the iframe — split it into multiple tools with focused widgets.

---

## Scaffold: minimal picker widget

**Install:**

```bash
npm install @modelcontextprotocol/sdk @modelcontextprotocol/ext-apps zod express
```

**Server (`src/server.ts`):**

```typescript
import { McpServer } from "@modelcontextprotocol/sdk/server/mcp.js";
import { StreamableHTTPServerTransport } from "@modelcontextprotocol/sdk/server/streamableHttp.js";
import { registerAppTool, registerAppResource, RESOURCE_MIME_TYPE }
  from "@modelcontextprotocol/ext-apps/server";
import express from "express";
import { readFileSync } from "node:fs";
import { createRequire } from "node:module";
import { z } from "zod";

const require = createRequire(import.meta.url);
const server = new McpServer({ name: "contact-picker", version: "1.0.0" });

// Inline the ext-apps browser bundle into the widget HTML.
// The iframe CSP blocks CDN script fetches — bundling is mandatory.
const bundle = readFileSync(
  require.resolve("@modelcontextprotocol/ext-apps/app-with-deps"), "utf8",
).replace(/export\{([^}]+)\};?\s*$/, (_, body) =>
  "globalThis.ExtApps={" +
  body.split(",").map((p) => {
    const [local, exported] = p.split(" as ").map((s) => s.trim());
    return `${exported ?? local}:${local}`;
  }).join(",") + "};",
);
const pickerHtml = readFileSync("./widgets/picker.html", "utf8")
  .replace("/*__EXT_APPS_BUNDLE__*/", () => bundle);

registerAppTool(server, "pick_contact", {
  description: "Open an interactive contact picker. User selects one contact.",
  annotations: { title: "Pick Contact", readOnlyHint: true },
  inputSchema: { filter: z.string().optional().describe("Name/email prefix filter") },
  _meta: { ui: { resourceUri: "ui://widgets/picker.html" } },
}, async ({ filter }) => {
  const contacts = await db.contacts.search(filter ?? "");
  return { content: [{ type: "text", text: JSON.stringify(contacts) }] };
});

registerAppResource(server, "Contact Picker", "ui://widgets/picker.html", {},
  async () => ({
    contents: [{ uri: "ui://widgets/picker.html", mimeType: RESOURCE_MIME_TYPE, text: pickerHtml }],
  }),
);

const app = express();
app.use(express.json());
app.post("/mcp", async (req, res) => {
  const transport = new StreamableHTTPServerTransport({ sessionIdGenerator: undefined });
  res.on("close", () => transport.close());
  await server.connect(transport);
  await transport.handleRequest(req, res, req.body);
});
app.listen(process.env.PORT ?? 3000);
```

For local-only widget apps (driving a desktop app, reading local files), swap the transport to `StdioServerTransport` and package via the `build-mcpb` skill.

**Widget (`widgets/picker.html`):**

```html
<!doctype html>
<meta charset="utf-8" />
<style>
  body { font: 14px system-ui; margin: 0; }
  ul { list-style: none; padding: 0; margin: 0; max-height: 300px; overflow-y: auto; }
  li { padding: 10px 14px; cursor: pointer; border-bottom: 1px solid #eee; }
  li:hover { background: #f5f5f5; }
  .sub { color: #666; font-size: 12px; }
</style>
<ul id="list"></ul>
<script type="module">
/*__EXT_APPS_BUNDLE__*/
const { App } = globalThis.ExtApps;
(async () => {
  const app = new App({ name: "ContactPicker", version: "1.0.0" }, {});
  const ul = document.getElementById("list");

  app.ontoolresult = ({ content }) => {
    const contacts = JSON.parse(content[0].text);
    ul.innerHTML = "";
    for (const c of contacts) {
      const li = document.createElement("li");
      li.innerHTML = `<div>${c.name}</div><div class="sub">${c.email}</div>`;
      li.addEventListener("click", () => {
        app.sendMessage({
          role: "user",
          content: [{ type: "text", text: `Selected contact: ${c.id} (${c.name})` }],
        });
      });
      ul.append(li);
    }
  };

  await app.connect();
})();
</script>
```

See `references/widget-templates.md` for more widget shapes.

---

## Design notes that save you a rewrite

**One widget per tool.** Resist the urge to build one mega-widget that does everything. One tool → one focused widget → one clear result shape. Claude reasons about these far better.

**Tool description must mention the widget.** Claude only sees the tool description when deciding what to call. "Opens an interactive picker" in the description is what makes Claude reach for it instead of guessing an ID.

**Widgets are optional at runtime.** Hosts that don't support the apps surface simply ignore `_meta.ui` and render the tool's text content normally. Since your tool handler already returns meaningful text/JSON (the widget's data), degradation is automatic — Claude sees the data directly instead of via the widget.

**Don't block on widget results for read-only tools.** A widget that just *displays* data (chart, preview) shouldn't require a user action to complete. Return the display widget *and* a text summary in the same result so Claude can continue reasoning without waiting.

**Layout-fork by item count, not by tool count.** If one use case is "show one result in detail" and another is "show many results side-by-side", don't make two tools — make one tool that accepts `items[]`, and let the widget pick a layout: `items.length === 1` → detail view, `> 1` → carousel. Keeps the server schema simple and lets Claude decide count naturally.

**Put Claude's reasoning in the payload.** A short `note` field on each item (why Claude picked it) rendered as a callout on the card gives users the reasoning inline with the choice. Mention this field in the tool description so Claude populates it.

**Normalize image shapes server-side.** If your data source returns images with wildly varying aspect ratios, rewrite to a predictable variant (e.g. square-bounded) *before* fetching for the data-URL inline. Then give the widget's image container a fixed `aspect-ratio` + `object-fit: contain` so everything sits centered.

**Follow host theme.** `app.getHostContext()?.theme` (after `connect()`) plus `app.onhostcontextchanged` for live updates. Toggle a `.dark` class on `<html>`, keep colors in CSS custom props with a `:root.dark {}` override block, set `color-scheme`. Disable `mix-blend-mode: multiply` in dark — it makes images vanish.

---

## Testing

**Claude Desktop** — current builds still require the `command`/`args` config shape (no native `"type": "http"`). Wrap with `mcp-remote` and force `http-only` transport so the SSE probe doesn't swallow widget-capability negotiation:

```json
{
  "mcpServers": {
    "my-server": {
      "command": "npx",
      "args": ["-y", "mcp-remote", "http://localhost:3000/mcp",
               "--allow-http", "--transport", "http-only"]
    }
  }
}
```

Desktop caches UI resources aggressively. After editing widget HTML, **fully quit** (⌘Q / Alt+F4, not window-close) and relaunch to force a cold resource re-fetch.

**Headless JSON-RPC loop** — fast iteration without clicking through Desktop:

```bash
# test.jsonl — one JSON-RPC message per line
{"jsonrpc":"2.0","id":1,"method":"initialize","params":{"protocolVersion":"2025-06-18","capabilities":{},"clientInfo":{"name":"t","version":"0"}}}
{"jsonrpc":"2.0","method":"notifications/initialized"}
{"jsonrpc":"2.0","id":2,"method":"tools/list"}
{"jsonrpc":"2.0","id":3,"method":"tools/call","params":{"name":"your_tool","arguments":{...}}}

(cat test.jsonl; sleep 10) | npx mcp-remote http://localhost:3000/mcp --allow-http
```

The `sleep` keeps stdin open long enough to collect all responses. Parse the jsonl output with `jq` or a Python one-liner.

**Widget dev loop** — avoid the ⌘Q-relaunch cycle entirely by serving the inlined widget HTML at a plain GET route with a fake `ExtApps` shim that fires `ontoolresult` from a query param:

```ts
app.get("/widget-preview", (_req, res) => {
  const shim = `globalThis.ExtApps={applyHostStyleVariables:()=>{},App:class{
    constructor(){this.h={}} ontoolresult;onhostcontextchanged;
    async connect(){const p=new URLSearchParams(location.search).get("payload");
      if(p)this.ontoolresult?.({content:[{type:"text",text:p}]});}
    getHostContext(){return{theme:"light"}}
    sendMessage(m){console.log("sendMessage",m)} updateModelContext(){}
    callServerTool(){return Promise.resolve({content:[]})} openLink(){} downloadFile(){}
  }};`;
  res.type("html").send(widgetHtml.replace("/*__EXT_APPS_BUNDLE__*/", shim));
});
```

Open `http://localhost:3000/widget-preview?payload={"rows":[...]}` in a normal browser tab and iterate with ordinary devtools.

**Host fallback** — use a host without the apps surface (or MCP Inspector) and confirm the tool's text content degrades gracefully.

**CSP debugging** — open the iframe's own devtools console. CSP violations are the #1 reason widgets silently fail (blank rectangle, no error in the main console). See `references/iframe-sandbox.md`.

---

## Reference files

- `references/iframe-sandbox.md` — CSP/sandbox constraints, the bundle-inlining pattern, image handling, host theming
- `references/widget-templates.md` — reusable HTML scaffolds for picker / confirm / progress / display
- `references/apps-sdk-messages.md` — the `App` class API: widget ↔ host ↔ server messaging, lifecycle & supersession
- `references/payload-budgeting.md` — host tool-result size caps, prune-then-truncate, heavy assets via `callServerTool`
- `references/abuse-protection.md` — Anthropic egress CIDRs, tiered rate limiting, `trust proxy`, response caching
- `references/directory-checklist.md` — pre-flight for connector-directory submission
