# Abuse protection for authless hosted servers

An authless StreamableHTTP server is reachable by anything on the internet.
There are three resources to protect: your compute, any upstream API quota
your tools consume, and egress bandwidth for large `callServerTool` payloads.

## You don't get a per-user identity

In authless mode there is no token and stateless transport gives no session
ID. Traffic from claude.ai is proxied through Anthropic's egress — every web
user arrives from the same small set of IPs:

```
160.79.104.0/21
153.61.216.0/21
2607:6bc0::/48
```

(See https://platform.claude.com/docs/en/api/ip-addresses.)

Claude Desktop, Claude Code, and other hosts connect **directly from the
user's machine**, so those *do* have distinct per-user IPs. Per-IP limiting
therefore works for direct-connect clients; for claude.ai you can only limit
the aggregate Anthropic pool. If true per-user limits matter, that's the
trigger to add OAuth.

## Tiered token-bucket (per-replica backstop)

```ts
const ANTHROPIC_CIDRS = ["160.79.104.0/21", "153.61.216.0/21", "2607:6bc0::/48"];
const TIERS = {
  anthropic: { capacity: 600, refillPerSec: 100 }, // shared pool
  other:     { capacity: 30,  refillPerSec: 2   }, // per-IP
};
```

Match `req.ip` against the CIDRs, pick a bucket (`"anthropic"` or
`"ip:<addr>"`), 429 + `Retry-After` on exhaust. This is a per-replica
backstop — cross-replica enforcement belongs at the edge (Cloudflare, Cloud
Armor), which keeps the containers stateless.

## `trust proxy` must match your topology

`req.ip` only honours `X-Forwarded-For` if `app.set('trust proxy', N)` is
set. `true` trusts every hop, which lets a direct client send
`X-Forwarded-For: 160.79.108.42` and claim the Anthropic tier. Set it to the
exact number of trusted hops (e.g. `1` behind a single LB, `2` behind
Cloudflare → origin LB) and **never `true` in production**.

## Hard-allowlisting Anthropic IPs is a product decision

Blocking everything outside these ranges locks out Desktop, Claude Code,
and every other MCP host. Use the CIDRs to **tier** rate limits, not to gate
access, unless claude.ai-only is an explicit goal.

## Cache upstream responses

For tools that wrap a third-party API, an in-process LRU keyed on the
normalized query (TTL hours, no secrets in the key) is the primary cost
control — repeat queries become free and absorb thundering-herd. Rate limits
are the safety net, not the first line.
